# Architecture overview
Source: https://modelcontextprotocol.io/docs/2026-07-28/learn/architecture

This overview of the Model Context Protocol (MCP) discusses its [scope](#scope) and [core concepts](#concepts-of-mcp), and provides an [example](#example) demonstrating each core concept.

Because MCP SDKs abstract away many concerns, most developers will likely find the [data layer protocol](#data-layer-protocol) section to be the most useful. It discusses how MCP servers can provide context to an AI application.

For specific implementation details, please refer to the documentation for your [language-specific SDK](/docs/2026-07-28/sdk).

## Scope

The Model Context Protocol includes the following projects:

* [MCP Specification](https://modelcontextprotocol.io/specification/latest): A specification of MCP that outlines the implementation requirements for clients and servers.
* [MCP SDKs](/docs/2026-07-28/sdk): SDKs for different programming languages that implement MCP.
* **MCP Development Tools**: Tools for developing MCP servers and clients, including the [MCP Inspector](https://github.com/modelcontextprotocol/inspector)
* [MCP Reference Server Implementations](https://github.com/modelcontextprotocol/servers): Reference implementations of MCP servers.

> [!NOTE]
>
> MCP focuses solely on the protocol for context exchange—it does not dictate
> how AI applications use LLMs or manage the provided context.

## Concepts of MCP

### Participants

MCP follows a client-server architecture where an MCP host — an AI application like [Claude Code](https://www.anthropic.com/claude-code) or [Claude Desktop](https://www.claude.ai/download) — establishes connections to one or more MCP servers. The MCP host accomplishes this by creating one MCP client for each MCP server. Each MCP client maintains a dedicated connection with its corresponding MCP server.

Local MCP servers that use the STDIO transport typically serve a single MCP client, whereas remote MCP servers that use the Streamable HTTP transport will typically serve many MCP clients.

The key participants in the MCP architecture are:

* **MCP Host**: The AI application that coordinates and manages one or multiple MCP clients
* **MCP Client**: A component that maintains a connection to an MCP server and obtains context from an MCP server for the MCP host to use
* **MCP Server**: A program that provides context to MCP clients

**For example**: Visual Studio Code acts as an MCP host. When Visual Studio Code establishes a connection to an MCP server, such as the [Sentry MCP server](https://docs.sentry.io/product/sentry-mcp/), the Visual Studio Code runtime instantiates an MCP client object that maintains the connection to the Sentry MCP server.
When Visual Studio Code subsequently connects to another MCP server, such as the [local filesystem server](https://github.com/modelcontextprotocol/servers/tree/main/src/filesystem), the Visual Studio Code runtime instantiates an additional MCP client object to maintain this connection.

```mermaid theme={null}
graph TB
    subgraph "MCP Host (AI Application)"
        Client1["MCP Client 1"]
        Client2["MCP Client 2"]
        Client3["MCP Client 3"]
        Client4["MCP Client 4"]
    end

    ServerA["MCP Server A - Local<br/>(e.g. Filesystem)"]
    ServerB["MCP Server B - Local<br/>(e.g. Database)"]
    ServerC["MCP Server C - Remote<br/>(e.g. Sentry)"]

    Client1 ---|"Dedicated<br/>connection"| ServerA
    Client2 ---|"Dedicated<br/>connection"| ServerB
    Client3 ---|"Dedicated<br/>connection"| ServerC
    Client4 ---|"Dedicated<br/>connection"| ServerC
```

Note that **MCP server** refers to the program that serves context data, regardless of
where it runs. MCP servers can execute locally or remotely. For example, when
Claude Desktop launches the [filesystem
server](https://github.com/modelcontextprotocol/servers/tree/main/src/filesystem),
the server runs locally on the same machine because it uses the STDIO
transport. This is commonly referred to as a "local" MCP server. The official
[Sentry MCP server](https://docs.sentry.io/product/sentry-mcp/) runs on the
Sentry platform, and uses the Streamable HTTP transport. This is commonly
referred to as a "remote" MCP server.

### Layers

MCP consists of two layers:

* **Data layer**: Defines the JSON-RPC based protocol for client-server communication, including capability and version discovery, and core primitives, such as tools, resources, prompts and notifications.
* **Transport layer**: Defines the communication mechanisms and channels that enable data exchange between clients and servers, including transport-specific connection establishment, message framing, and authorization.

Conceptually the data layer is the inner layer, while the transport layer is the outer layer.

#### Data layer

The data layer implements a [JSON-RPC 2.0](https://www.jsonrpc.org/) based exchange protocol that defines the message structure and semantics.
This layer includes:

* **Discovery**: Lets clients query a server's supported protocol versions, capabilities, and identity through the `server/discover` request
* **Server features**: Enables servers to provide core functionality including tools for AI actions, resources for context data, and prompts for interaction templates from and to the client
* **Client features**: Enables servers to elicit input from the user.
* **Utility features**: Supports additional capabilities like notifications for real-time updates and progress tracking for long-running operations

#### Transport layer

The transport layer manages communication channels and authentication between clients and servers. It handles connection establishment, message framing, and secure communication between MCP participants.

MCP supports two transport mechanisms:

* **Stdio transport**: Uses standard input/output streams for direct process communication between local processes on the same machine, providing optimal performance with no network overhead.
* **Streamable HTTP transport**: Uses HTTP POST for client-to-server messages with optional Server-Sent Events for streaming capabilities. This transport enables remote server communication and supports standard HTTP authentication methods including bearer tokens, API keys, and custom headers. MCP recommends using OAuth to obtain authentication tokens.

The transport layer abstracts communication details from the protocol layer, enabling the same JSON-RPC 2.0 message format across all transport mechanisms.

### Data Layer Protocol

A core part of MCP is defining the schema and semantics between MCP clients and MCP servers. Developers will likely find the data layer — in particular, the set of [primitives](#primitives) — to be the most interesting part of MCP. It is the part of MCP that defines the ways developers can share context from MCP servers to MCP clients.

MCP uses [JSON-RPC 2.0](https://www.jsonrpc.org/) as its underlying RPC protocol. Clients send requests and servers respond to them. Servers can request input from the client through the [Multi Round-Trip Requests](/specification/2026-07-28/basic/patterns/mrtr) pattern. Notifications can be used when no response is required.

#### Statelessness and discovery

MCP is a stateless protocol (Every request contains all the information needed to process it, so servers infer nothing from previous requests). Every request carries the protocol version and the capabilities (Features and operations that a client or server supports, such as tools, resources, or prompts) relevant to that request in its `_meta` field, so the server can process each request on its own. Clients should also identify themselves in the same field unless configured not to. Servers advertise their supported versions and capabilities through the mandatory [`server/discover`](/specification/2026-07-28/server/discover) request, which clients may send before any other request. Detailed information can be found in the [specification](/specification/2026-07-28/basic/index#statelessness), and the [example](#example) showcases the per-request metadata and the discovery sequence.

#### Primitives

MCP primitives are the most important concept within MCP. They define what clients and servers can offer each other. These primitives specify the types of contextual information that can be shared with AI applications and the range of actions that can be performed.

MCP defines three core primitives that *servers* can expose:

* **Tools**: Executable functions that AI applications can invoke to perform actions (e.g., file operations, API calls, database queries)
* **Resources**: Data sources that provide contextual information to AI applications (e.g., file contents, database records, API responses)
* **Prompts**: Reusable templates that help structure interactions with language models (e.g., system prompts, few-shot examples)

Each primitive type has associated methods for discovery (`*/list`), and for either retrieval (`resources/read`, `prompts/get`) or execution (`tools/call`).
MCP clients will use the `*/list` methods to discover available primitives. For example, a client can list the available tools (`tools/list`), provide them to a model, and execute the ones that the model calls (`tools/call`). This design allows listings to be dynamic.

As a concrete example, consider an MCP server that provides context about a database. It can expose tools for querying the database, a resource that contains the schema of the database, and a prompt that includes few-shot examples for interacting with the tools.

For more details about server primitives see [server concepts](./server-concepts).

MCP also defines primitives that *clients* can expose. These primitives allow MCP server authors to build richer interactions.

* **Elicitation**: Allows servers to request additional information from users. This is useful when server authors want to get more information from the user, or ask for confirmation of an action. Servers request user input with the `elicitation/create` method.

Elicitation requests are delivered through the [Multi Round-Trip Requests](/specification/2026-07-28/basic/patterns/mrtr) pattern, explained in the [elicitation overview](/docs/2026-07-28/learn/client-concepts#elicitation).

For more details about client primitives see [client concepts](./client-concepts).

Roots and sampling, which are client features, and protocol logging, which is a server feature, are [deprecated](/specification/2026-07-28/deprecated) as of protocol version `2026-07-28`. New implementations should use the following alternatives:

* **Roots**: Pass directories or files through tool parameters, resource URIs, or server configuration.
* **Sampling**: Integrate directly with LLM provider APIs. The protocol does not define a replacement for requesting completions through the client.
* **Logging**: [Log to `stderr`](/docs/2026-07-28/tools/debugging#implementing-logging) for stdio servers, or use [OpenTelemetry](https://opentelemetry.io/).

Besides server and client primitives, the protocol supports optional [extensions](/extensions/overview) that build on the core protocol. For example, the [Tasks extension](/extensions/tasks/overview) lets servers return a durable handle for long-running requests, so clients can poll for status and retrieve the result later.

#### Notifications

The protocol supports real-time notifications to enable dynamic updates between servers and clients. For example, when a server's available tools change (such as when new functionality becomes available or existing tools are modified), the server can send tool update notifications to inform connected clients about these changes. Notifications are sent as JSON-RPC 2.0 notification messages (without expecting a response). Change notifications are opt-in: the client opens a long-lived [`subscriptions/listen`](/specification/2026-07-28/basic/patterns/subscriptions) stream naming the notification types it wants to receive, and the server delivers matching notifications on that stream.

## Example

### Data Layer

This section provides a step-by-step walkthrough of an MCP client-server interaction, focusing on the data layer protocol. We'll demonstrate discovery, tool operations, and notifications using JSON-RPC 2.0 messages.

**1. Discovery**

As described in the [statelessness and discovery](#statelessness-and-discovery) section, every MCP request carries the protocol version and client capabilities in its `_meta` field, and clients should also include their identity there. A client that wants to learn what a server supports before issuing other requests sends a `server/discover` request, which every server must implement. The discovery response is typically cacheable, meaning it can be re-used so the discovery flow does not need to be performed for every request.

```json Discover Request theme={null}
{
  "jsonrpc": "2.0",
  "id": 1,
  "method": "server/discover",
  "params": {
    "_meta": {
      "io.modelcontextprotocol/protocolVersion": "2026-07-28",
      "io.modelcontextprotocol/clientInfo": {
        "name": "example-client",
        "version": "1.0.0"
      },
      "io.modelcontextprotocol/clientCapabilities": {
        "elicitation": {}
      }
    }
  }
}
```

```json Discover Response theme={null}
{
  "jsonrpc": "2.0",
  "id": 1,
  "result": {
    "resultType": "complete",
    "supportedVersions": ["2026-07-28"],
    "capabilities": {
      "tools": {
        "listChanged": true
      },
      "resources": {}
    },
    "_meta": {
      "io.modelcontextprotocol/serverInfo": {
        "name": "example-server",
        "version": "1.0.0"
      }
    },
    "ttlMs": 3600000,
    "cacheScope": "public"
  }
}
```

#### Understanding the Discovery Exchange

The `_meta` fields and the discovery response together serve several purposes:

1. **Protocol Version Selection**: The `io.modelcontextprotocol/protocolVersion` field declares the version the client is speaking on this request, and `supportedVersions` in the response lists the versions the server accepts. If a server does not support the requested version, it rejects the request with an `UnsupportedProtocolVersionError` listing the versions it does support, and the client retries with a mutually supported version.

2. **Capability Discovery**: The client declares its capabilities in `io.modelcontextprotocol/clientCapabilities` on every request, and the server returns its own `capabilities` object from `server/discover`. This tells each party which [primitives](#primitives) the other can handle (tools, resources, prompts) and whether change [notifications](#notifications) are available, so unsupported operations are never attempted.

3. **Identity Exchange**: The `io.modelcontextprotocol/clientInfo` field in the request's `_meta` and the `io.modelcontextprotocol/serverInfo` field in the result's `_meta` provide identification and versioning information for display, logging, and debugging.

In this example, the exchange demonstrates how MCP capabilities are declared:

**Client Capabilities**:

* `"elicitation": {}` - The client declares it can gather additional input from the user when the server requests it

**Server Capabilities**:

* `"tools": {"listChanged": true}` - The server supports the tools primitive and can honor a `toolsListChanged` filter in [`subscriptions/listen`](/specification/2026-07-28/basic/patterns/subscriptions). Clients that request this filter receive `notifications/tools/list_changed` when the tool list changes.
* `"resources": {}` - The server also supports the resources primitive (can handle `resources/list` and `resources/read` methods)

Calling `server/discover` is optional. Because every request carries the same `_meta` fields, a client is free to send any request directly and handle a version error if one comes back. Discovery is a convenient way to fetch the server's identity, capabilities, and supported versions in a single request.

#### How This Works in AI Applications

The AI application's MCP client manager connects to configured servers and stores their discovered capabilities for later use. The application uses this information to determine which servers can provide specific types of functionality (tools, resources, prompts) and whether they support real-time updates. In the Python SDK, discovery happens while the client connects. The results are then available on the client object.

```python Pseudo-code for AI application discovery theme={null}
# Pseudo Code
async with Client(stdio_client(server_config)) as client:
    if client.server_capabilities.tools:
        app.register_mcp_server(client, supports_tools=True)
    app.set_server_ready(client)
```

**2. Tool Discovery (Primitives)**

The client can discover available tools by sending a `tools/list` request. This request is fundamental to MCP's tool discovery mechanism: it allows clients to understand what tools are available on the server before attempting to use them.

```json Tools List Request theme={null}
{
  "jsonrpc": "2.0",
  "id": 2,
  "method": "tools/list",
  "params": {
    "_meta": {
      "io.modelcontextprotocol/protocolVersion": "2026-07-28",
      "io.modelcontextprotocol/clientInfo": {
        "name": "example-client",
        "version": "1.0.0"
      },
      "io.modelcontextprotocol/clientCapabilities": {
        "elicitation": {}
      }
    }
  }
}
```

```json Tools List Response theme={null}
{
  "jsonrpc": "2.0",
  "id": 2,
  "result": {
    "resultType": "complete",
    "tools": [
      {
        "name": "calculator_arithmetic",
        "title": "Calculator",
        "description": "Perform mathematical calculations including basic arithmetic, trigonometric functions, and algebraic operations",
        "inputSchema": {
          "type": "object",
          "properties": {
            "expression": {
              "type": "string",
              "description": "Mathematical expression to evaluate (e.g., '2 + 3 * 4', 'sin(30)', 'sqrt(16)')"
            }
          },
          "required": ["expression"]
        }
      },
      {
        "name": "weather_current",
        "title": "Weather Information",
        "description": "Get current weather information for any location worldwide",
        "inputSchema": {
          "type": "object",
          "properties": {
            "location": {
              "type": "string",
              "description": "City name, address, or coordinates (latitude,longitude)"
            },
            "units": {
              "type": "string",
              "enum": ["metric", "imperial", "kelvin"],
              "description": "Temperature units to use in response",
              "default": "metric"
            }
          },
          "required": ["location"]
        }
      }
    ],
    "ttlMs": 300000,
    "cacheScope": "public",
    "_meta": {
      "io.modelcontextprotocol/serverInfo": {
        "name": "example-server",
        "version": "1.0.0"
      }
    }
  }
}
```

#### Understanding the Tool Discovery Request

The `tools/list` request requires no parameters beyond the standard `_meta` fields that accompany every MCP request. It also accepts an optional `cursor` parameter for [pagination](/specification/2026-07-28/server/utilities/pagination), which the example above omits.

#### Understanding the Tool Discovery Response

The response contains a `tools` array that provides comprehensive metadata about each available tool. This array-based structure allows servers to expose multiple tools simultaneously while maintaining clear boundaries between different functionalities.

Each tool object in the response includes several key fields:

* **`name`**: A unique identifier for the tool within the server's namespace. This serves as the primary key for tool execution and should follow a clear naming pattern (e.g., `calculator_arithmetic` rather than just `calculate`)
* **`title`**: A human-readable display name for the tool that clients can show to users
* **`description`**: Detailed explanation of what the tool does and when to use it
* **`inputSchema`**: A JSON Schema that defines the expected input parameters, enabling type validation and providing clear documentation about required and optional parameters

The result is marked `"resultType": "complete"` and carries two caching fields. `ttlMs` is a freshness hint in milliseconds, so this tool list can be cached for five minutes. `cacheScope` indicates who may reuse the response. The specification's [caching utility](/specification/2026-07-28/server/utilities/caching) defines the full rules.

#### How This Works in AI Applications

The AI application fetches available tools from all connected MCP servers and combines them into a unified tool registry that the language model can access. This allows the LLM to understand what actions it can perform and automatically generates the appropriate tool calls during conversations.

```python Pseudo-code for AI application tool discovery theme={null}
# Pseudo-code using MCP Python SDK patterns
available_tools = []
for client in app.mcp_clients():
    tools_response = await client.list_tools()
    available_tools.extend(tools_response.tools)
conversation.register_available_tools(available_tools)
```

Clients that federate many servers can use [progressive tool discovery](/docs/2026-07-28/develop/clients/client-best-practices#progressive-tool-discovery) rather than loading every tool upfront.

**3. Tool Execution (Primitives)**

The client can now execute a tool using the `tools/call` method. This demonstrates how MCP primitives are used in practice: after discovering available tools, the client can invoke them with appropriate arguments.

#### Understanding the Tool Execution Request

The `tools/call` request follows a structured format that ensures type safety and clear communication between client and server. Note that we're using the proper tool name from the discovery response (`weather_current`) rather than a simplified name:

```json Tool Call Request theme={null}
{
  "jsonrpc": "2.0",
  "id": 3,
  "method": "tools/call",
  "params": {
    "name": "weather_current",
    "arguments": {
      "location": "San Francisco",
      "units": "imperial"
    },
    "_meta": {
      "io.modelcontextprotocol/protocolVersion": "2026-07-28",
      "io.modelcontextprotocol/clientInfo": {
        "name": "example-client",
        "version": "1.0.0"
      },
      "io.modelcontextprotocol/clientCapabilities": {
        "elicitation": {}
      }
    }
  }
}
```

```json Tool Call Response theme={null}
{
  "jsonrpc": "2.0",
  "id": 3,
  "result": {
    "resultType": "complete",
    "content": [
      {
        "type": "text",
        "text": "Current weather in San Francisco: 68°F, partly cloudy with light winds from the west at 8 mph. Humidity: 65%"
      }
    ],
    "_meta": {
      "io.modelcontextprotocol/serverInfo": {
        "name": "example-server",
        "version": "1.0.0"
      }
    }
  }
}
```

#### Key Elements of Tool Execution

The request structure includes several important components:

1. **`name`**: Must match exactly the tool name from the discovery response (`weather_current`). This ensures the server can correctly identify which tool to execute.

2. **`arguments`**: Contains the input parameters as defined by the tool's `inputSchema`. In this example:
   * `location`: "San Francisco" (required parameter)
   * `units`: "imperial" (optional parameter, defaults to "metric" if not specified)

3. **`_meta`**: Carries the standard per-request fields: the protocol version and client capabilities that every MCP request must include, plus the client's identity, which clients should include unless configured not to.

4. **JSON-RPC Structure**: Uses standard JSON-RPC 2.0 format with unique `id` for request-response correlation.

#### Understanding the Tool Execution Response

The response demonstrates MCP's flexible content system:

1. **`content` Array**: Tool responses return an array of content objects, allowing for rich, multi-format responses (text, images, resources, etc.)

2. **Content Types**: Each content object has a `type` field. In this example, `"type": "text"` indicates [text content](/specification/2026-07-28/server/tools#text-content). Tool results can also contain [images](/specification/2026-07-28/server/tools#image-content) (`image`), [audio](/specification/2026-07-28/server/tools#audio-content) (`audio`), [resource links](/specification/2026-07-28/server/tools#resource-links) (`resource_link`), and [embedded resources](/specification/2026-07-28/server/tools#embedded-resources) (`resource`). Not every model accepts all of these types, so clients may need to handle content that their model does not support.

3. **Structured Content** (optional): Tools can also return [structured content](/specification/2026-07-28/server/tools#structured-content), a JSON value in the `structuredContent` field of the result. The tool in this example returns only text.

This execution pattern allows AI applications to dynamically invoke server functionality and receive responses that can be integrated into conversations with language models.

#### How This Works in AI Applications

When the language model decides to use a tool during a conversation, the AI application intercepts the tool call, routes it to the appropriate MCP server, executes it, and returns the results back to the LLM as part of the conversation flow. This enables the LLM to access real-time data and perform actions in the external world.

```python theme={null}
# Pseudo-code for AI application tool execution
async def handle_tool_call(conversation, tool_name, arguments):
    client = app.find_mcp_client_for_tool(tool_name)
    result = await client.call_tool(tool_name, arguments)
    conversation.add_tool_result(result.content)
```

**4. Real-time Updates (Notifications)**

MCP supports real-time notifications that enable servers to inform clients about changes without being polled for them. This demonstrates the notification system, a key feature that keeps clients synchronized and responsive.

#### Subscribing to Changes

Change notifications are opt-in. To receive them, the client opens a long-lived notification stream by sending a [`subscriptions/listen`](/specification/2026-07-28/basic/patterns/subscriptions) request with a `notifications` filter naming the event types it wants. Here the client asks for tool list changes:

```json Listen Request theme={null}
{
  "jsonrpc": "2.0",
  "id": 4,
  "method": "subscriptions/listen",
  "params": {
    "_meta": {
      "io.modelcontextprotocol/protocolVersion": "2026-07-28",
      "io.modelcontextprotocol/clientInfo": {
        "name": "example-client",
        "version": "1.0.0"
      },
      "io.modelcontextprotocol/clientCapabilities": {
        "elicitation": {}
      }
    },
    "notifications": {
      "toolsListChanged": true
    }
  }
}
```

Every client request carries the `io.modelcontextprotocol/protocolVersion` and `io.modelcontextprotocol/clientCapabilities` fields in `_meta`, and normally `io.modelcontextprotocol/clientInfo` as well, so the server can identify the client without relying on connection state.

The server acknowledges the subscription with `notifications/subscriptions/acknowledged`, which is the first message carrying that subscription's ID in `_meta` (the server sends no other notification for that subscription before it). Its `notifications` field reflects the subset of the requested filter the server agreed to honor, with unsupported notification types omitted:

```json Acknowledgment theme={null}
{
  "jsonrpc": "2.0",
  "method": "notifications/subscriptions/acknowledged",
  "params": {
    "_meta": {
      "io.modelcontextprotocol/subscriptionId": 4
    },
    "notifications": {
      "toolsListChanged": true
    }
  }
}
```

#### Understanding Tool List Change Notifications

After the acknowledgment, when the server's available tools change (for example, when new functionality becomes available, existing tools are modified, or tools become temporarily unavailable), the server delivers a notification on that stream:

```json Notification theme={null}
{
  "jsonrpc": "2.0",
  "method": "notifications/tools/list_changed",
  "params": {
    "_meta": {
      "io.modelcontextprotocol/subscriptionId": 4
    }
  }
}
```

#### Key Features of MCP Notifications

1. **No Response Required**: Notice there's no `id` field in the notification. This follows JSON-RPC 2.0 notification semantics where no response is expected or sent.

2. **Opt-In Based**: This notification is only sent to clients that requested `"toolsListChanged": true` in their `subscriptions/listen` filter, and it is only available from servers that declared `"listChanged": true` in their tools capability (as shown in Step 1).

3. **Subscription-ID Tagging**: Every notification on the stream carries `io.modelcontextprotocol/subscriptionId` in `_meta`. The value is the JSON-RPC ID of the `subscriptions/listen` request that opened the stream (`4` in this example), so clients can correlate each notification with the subscription that produced it.

4. **Event-Driven**: The server decides when to send notifications based on internal state changes, making MCP connections dynamic and responsive.

5. **Best Effort**: There are no guarantees that every notification will be sent or received, particularly across transport reconnects. Clients should also rely on polling to preserve freshness of results.

#### Client Response to Notifications

Upon receiving this notification, the client typically reacts by requesting the updated tool list. This creates a refresh cycle that keeps the client's understanding of available tools current:

```json Request theme={null}
{
  "jsonrpc": "2.0",
  "id": 5,
  "method": "tools/list",
  "params": {
    "_meta": {
      "io.modelcontextprotocol/protocolVersion": "2026-07-28",
      "io.modelcontextprotocol/clientInfo": {
        "name": "example-client",
        "version": "1.0.0"
      },
      "io.modelcontextprotocol/clientCapabilities": {
        "elicitation": {}
      }
    }
  }
}
```

#### Why Notifications Matter

This notification system is crucial for several reasons:

1. **Dynamic Environments**: Tools may come and go based on server state, external dependencies, or user permissions
2. **Efficiency**: Clients are notified when updates occur, so they can poll less often
3. **Consistency**: Helps clients keep their view of available server capabilities up to date
4. **Real-time Collaboration**: Enables responsive AI applications that can adapt to changing contexts

This notification pattern extends beyond tools to other MCP primitives, enabling comprehensive real-time synchronization between clients and servers.

#### How This Works in AI Applications

The AI application keeps a notification stream open for the changes it cares about. When one arrives, it immediately refreshes its tool registry and updates the LLM's available capabilities. This ensures that ongoing conversations always have access to the most current set of tools, and the LLM can dynamically adapt to new functionality as it becomes available.

```python theme={null}
# Pseudo-code for AI application notification handling
async def follow_tool_changes(client):
    async with client.listen(tools_list_changed=True) as sub:
        async for _event in sub:
            tools_response = await client.list_tools()
            app.update_available_tools(client, tools_response.tools)
            if app.conversation.is_active():
                app.conversation.notify_llm_of_new_capabilities()
```