# Understanding MCP clients
Source: https://modelcontextprotocol.io/docs/2026-07-28/learn/client-concepts

MCP clients are instantiated by host applications to communicate with particular MCP servers. The host application, like Claude.ai or an IDE, manages the overall user experience and coordinates multiple clients. Each client handles one direct communication with one server.

Understanding the distinction is important: the *host* is the application users interact with, while *clients* are the protocol-level components that enable server connections.

## Core Client Features

In addition to making use of context provided by servers, clients can provide features to servers, such as [elicitation](/specification/2026-07-28/client/elicitation). These allow server authors to build richer interactions.

### Elicitation

Elicitation enables servers to request specific information from users during interactions, creating more dynamic and responsive workflows. For example, a server booking travel may ask for the user's preferences on airplane seats, room type or their contact number to finalize a booking.

#### Overview

Elicitation provides a structured way for servers to gather necessary information on demand. Instead of requiring all information up front or failing when data is missing, servers can pause their operations to request specific inputs from users. This creates more flexible interactions where servers adapt to user needs rather than following rigid patterns.

Elicitation supports two modes:

* **Form mode**: The server asks the client to collect structured data from the user. The request includes a schema that the client uses to build an input form and validate the response.
* **URL mode**: The server provides a URL for the user to open. The interaction happens out of band and its data never passes through the client, which makes this mode suitable for sensitive flows such as credential entry or third-party OAuth authorization.

Elicitation follows the [Multi Round-Trip Requests](/specification/2026-07-28/basic/patterns/mrtr) (MRTR) pattern. When a server needs user input while processing a request such as `tools/call`, it responds with an `InputRequiredResult` whose `inputRequests` field carries one or more `elicitation/create` requests. The client gathers the input and retries the original request, attaching the collected `inputResponses` and echoing back any `requestState` the server included.

Clients declare the modes they support in the `elicitation` capability of each request, and servers must not use any other mode. An empty object (`{}`) declares form mode only, while `{ "form": {}, "url": {} }` declares both.

**Elicitation flow:**

```mermaid theme={null}
sequenceDiagram
    participant User
    participant Client
    participant Server

    Client->>Server: tools/call (id: 1)
    Note over Server: Server needs more information
    Server-->>Client: InputRequiredResult with elicitation/create request

    Note over Client,User: Human interaction
    Client->>User: Present elicitation UI
    User-->>Client: Provide requested information

    Note over Client,Server: Retry request with user input
    Client->>Server: tools/call (id: 2, inputResponses)

    Note over Server: Continue processing with new information
    Server-->>Client: Final result
```

The flow enables dynamic information gathering. Servers can request specific data when needed, users provide information through appropriate UI, and servers complete the retried request with the newly acquired context.

**Elicitation example:**

The following messages continue building on the [travel planning scenario](/docs/2026-07-28/learn/server-concepts#the-complete-flow). The client calls the `bookVacation` tool:

```json theme={null}
{
  "jsonrpc": "2.0",
  "id": 1,
  "method": "tools/call",
  "params": {
    "name": "bookVacation",
    "arguments": {
      "outboundFlight": "EX101",
      "returnFlight": "EX102",
      "hotelId": "beachfront-hotel"
    },
    "_meta": {
      "io.modelcontextprotocol/protocolVersion": "2026-07-28",
      "io.modelcontextprotocol/clientInfo": {
        "name": "example-client",
        "version": "1.0.0"
      },
      "io.modelcontextprotocol/clientCapabilities": {
        "elicitation": {}
      }
    }
  }
}
```

The server needs the user to confirm the booking, so it responds with an `InputRequiredResult`. Its `resultType` of `"input_required"` indicates that the client must provide additional input before the server can complete the request:

```json theme={null}
{
  "jsonrpc": "2.0",
  "id": 1,
  "result": {
    "resultType": "input_required",
    "inputRequests": {
      "bookingConfirmation": {
        "method": "elicitation/create",
        "params": {
          "mode": "form",
          "message": "Please confirm your Barcelona vacation booking: flights June 15-22, beachfront hotel, total $3,000.",
          "requestedSchema": {
            "type": "object",
            "properties": {
              "confirmBooking": {
                "type": "boolean",
                "description": "Confirm the booking (Flights + Hotel = $3,000)"
              },
              "seatPreference": {
                "type": "string",
                "enum": ["window", "aisle", "no preference"],
                "description": "Preferred seat type for flights"
              },
              "roomType": {
                "type": "string",
                "enum": ["sea view", "city view", "garden view"],
                "description": "Preferred room type at hotel"
              },
              "travelInsurance": {
                "type": "boolean",
                "default": false,
                "description": "Add travel insurance ($150)"
              }
            },
            "required": ["confirmBooking"]
          }
        }
      }
    },
    "requestState": "opaque-string-from-the-server",
    "_meta": {
      "io.modelcontextprotocol/serverInfo": {
        "name": "travel-server",
        "version": "1.0.0"
      }
    }
  }
}
```

After the user fills in the form, the client retries the call with a new `id`. The retry carries the user's answers in `inputResponses`, under the same `bookingConfirmation` key as the server's request, and the exact `requestState` value from the result:

```json theme={null}
{
  "jsonrpc": "2.0",
  "id": 2,
  "method": "tools/call",
  "params": {
    "name": "bookVacation",
    "arguments": {
      "outboundFlight": "EX101",
      "returnFlight": "EX102",
      "hotelId": "beachfront-hotel"
    },
    "inputResponses": {
      "bookingConfirmation": {
        "action": "accept",
        "content": {
          "confirmBooking": true,
          "seatPreference": "window",
          "roomType": "sea view",
          "travelInsurance": false
        }
      }
    },
    "requestState": "opaque-string-from-the-server",
    "_meta": {
      "io.modelcontextprotocol/protocolVersion": "2026-07-28",
      "io.modelcontextprotocol/clientInfo": {
        "name": "example-client",
        "version": "1.0.0"
      },
      "io.modelcontextprotocol/clientCapabilities": {
        "elicitation": {}
      }
    }
  }
}
```

The server completes the booking and returns a `CallToolResult`. Its `resultType` of `"complete"` indicates that the request completed successfully:

```json theme={null}
{
  "jsonrpc": "2.0",
  "id": 2,
  "result": {
    "resultType": "complete",
    "content": [
      {
        "type": "text",
        "text": "Booked flights EX101 and EX102 and a sea view room at the beachfront hotel."
      }
    ],
    "_meta": {
      "io.modelcontextprotocol/serverInfo": {
        "name": "travel-server",
        "version": "1.0.0"
      }
    }
  }
}
```

#### When to Use Elicitation

Use tool parameters for input that the model can take from the conversation. Use elicitation when the user has to decide or provide something while the server processes a request, such as confirming a deletion or choosing between two matching customers.

If the client didn't declare the mode that the server needs, return a [`MissingRequiredClientCapabilityError`](/specification/2026-07-28/schema#missingrequiredclientcapabilityerror). If the user declines, cancels, or answers no, don't carry out the action.

#### Example: Holiday Booking Approval

A travel booking server demonstrates elicitation's power through the final booking confirmation process. When a user has selected their ideal vacation package to Barcelona, the server needs to gather final approval and any missing details before proceeding.

The server elicits booking confirmation with a structured request that includes the trip summary (Barcelona flights June 15-22, beachfront hotel, total \$3,000) and fields for any additional preferences—such as seat selection, room type, or travel insurance options.

As the booking progresses, the server elicits contact information needed to complete the reservation. It might ask for traveler details for flight bookings, special requests for the hotel, or emergency contact information.

#### User Interaction Model

Elicitation interactions are designed to be clear, contextual, and respectful of user autonomy:

**Request presentation**: Clients display elicitation requests with clear context about which server is asking, why the information is needed, and how it will be used. The request message explains the purpose while the schema provides structure and validation.

**Response options**: Users can provide the requested information through appropriate UI controls (text fields, dropdowns, checkboxes), explicitly decline to provide it, or dismiss the request without making a choice. These map to the `accept`, `decline`, and `cancel` actions. Clients validate responses against the provided schema before returning them to servers.

**URL handling**: For URL mode, clients show the full URL and gather explicit consent before opening it, and never fetch the URL automatically. The client only learns whether the user consented. The interaction itself stays between the user and the target site.

**Privacy considerations**: Servers must not use form mode to request sensitive information such as passwords, API keys, access tokens, or payment credentials. Those interactions belong in URL mode, which keeps the data out of band so it never passes through the client or the LLM context. Clients warn about suspicious requests and let users review form data before sending.

## Deprecated Features

> [!WARNING]
>
> Roots and sampling are [deprecated](/specification/2026-07-28/deprecated) as of protocol version `2026-07-28` and scheduled for removal. New implementations should use the following alternatives:
>
> * **Roots**: Pass directories or files through tool parameters, resource URIs, or server configuration.
> * **Sampling**: Integrate directly with LLM provider APIs. The protocol does not define a replacement for requesting completions through the client.