# Understanding MCP servers
Source: https://modelcontextprotocol.io/docs/2026-07-28/learn/server-concepts

MCP servers are programs that expose specific capabilities to AI applications through standardized protocol interfaces.

Common examples include file system servers for document access, database servers for data queries, GitHub servers for code management, Slack servers for team communication, and calendar servers for scheduling.

## Core Server Features

Servers provide functionality through three building blocks:

| Feature | Explanation | Examples | Who controls it |
| - | - | - | - |
| **Tools** | Functions that the model calls, based on the user's request, and the server runs. Tools can write to databases, call external APIs, modify files, or trigger other logic. | Search flights Send messages Create calendar events | Model |
| **Resources** | Passive data sources that provide read-only access to information for context, such as file contents, database schemas, or API documentation. | Retrieve documents Access knowledge bases Read calendars | Application |
| **Prompts** | Pre-built instruction templates that tell the model to work with specific tools and resources. | Plan a vacation Summarize my meetings Draft an email | User |

We will use a hypothetical scenario to demonstrate the role of each of these features, and show how they can work together. Examples with a `jsonrpc` field are complete messages, and the rest are excerpts.

Every request carries the [protocol version and client capabilities](/docs/2026-07-28/learn/architecture#statelessness-and-discovery) in `_meta`, and every result has a [`resultType`](/specification/2026-07-28/basic/index#responses).

### Tools

Tools enable AI models to perform actions. Each tool defines a specific operation with typed inputs and outputs. The model requests tool execution based on context.

#### How Tools Work

Tools are schema-defined interfaces that models can call. MCP uses JSON Schema for validation. Each tool performs a single operation with clearly defined inputs and outputs. Tools may require user consent prior to execution, helping to ensure users maintain control over actions taken by a model.

**Protocol operations:**

| Method | Purpose | Returns |
| - | - | - |
| `tools/list` | Discover available tools | Array of tool definitions with schemas |
| `tools/call` | Execute a specific tool | Tool execution result |

**Example tool definition, as returned by `tools/list`:**

```json theme={null}
{
  "name": "searchFlights",
  "title": "Search Flights",
  "description": "Search for available flights",
  "inputSchema": {
    "type": "object",
    "properties": {
      "origin": { "type": "string", "description": "Departure city" },
      "destination": { "type": "string", "description": "Arrival city" },
      "date": {
        "type": "string",
        "format": "date",
        "description": "Travel date"
      }
    },
    "required": ["origin", "destination", "date"]
  },
  "outputSchema": {
    "type": "object",
    "properties": {
      "flights": {
        "type": "array",
        "items": {
          "type": "object",
          "properties": {
            "flightNumber": { "type": "string" },
            "priceUsd": { "type": "number" }
          },
          "required": ["flightNumber", "priceUsd"]
        }
      }
    },
    "required": ["flights"]
  }
}
```

#### Example: Travel Booking

Tools enable AI applications to perform actions on behalf of users. In a travel planning scenario, the AI application might use several tools to help book a vacation:

**Flight Search**

Queries multiple airlines and returns structured flight options. The arguments in the `tools/call` request conform to the tool's `inputSchema`:

```json theme={null}
{
  "jsonrpc": "2.0",
  "id": 1,
  "method": "tools/call",
  "params": {
    "name": "searchFlights",
    "arguments": {
      "origin": "New York",
      "destination": "Barcelona",
      "date": "2027-06-15"
    },
    "_meta": {
      "io.modelcontextprotocol/protocolVersion": "2026-07-28",
      "io.modelcontextprotocol/clientInfo": {
        "name": "example-client",
        "version": "1.0.0"
      },
      "io.modelcontextprotocol/clientCapabilities": { "elicitation": {} }
    }
  }
}
```

The result's `structuredContent` conforms to the tool's `outputSchema`. For backwards compatibility, the result also includes the serialized JSON as text:

```json theme={null}
{
  "jsonrpc": "2.0",
  "id": 1,
  "result": {
    "resultType": "complete",
    "content": [
      {
        "type": "text",
        "text": "{\"flights\":[{\"flightNumber\":\"EX101\",\"priceUsd\":640}]}"
      }
    ],
    "structuredContent": {
      "flights": [{ "flightNumber": "EX101", "priceUsd": 640 }]
    },
    "_meta": {
      "io.modelcontextprotocol/serverInfo": {
        "name": "travel-server",
        "version": "1.0.0"
      }
    }
  }
}
```

The other tools are called the same way, with their own `name` and `arguments`.

**Calendar Blocking**

Marks the travel dates in the user's calendar.

```json theme={null}
{
  "name": "createCalendarEvent",
  "arguments": {
    "title": "Barcelona Trip",
    "startDate": "2027-06-15",
    "endDate": "2027-06-22"
  }
}
```

**Email notification**

Sends an automated out-of-office message to colleagues.

```json theme={null}
{
  "name": "sendEmail",
  "arguments": {
    "to": "team@example.com",
    "subject": "Out of Office",
    "body": "I am out of the office from June 15 to June 22."
  }
}
```

#### User Interaction Model

Tools are model-controlled: the model decides when to call them. The AI application sends the calls to the server. However, MCP emphasizes human oversight through several mechanisms.

For trust and safety, applications can implement user control through various mechanisms, such as:

* Displaying available tools in the UI, enabling users to define whether a tool should be made available in specific interactions
* Approval dialogs for individual tool executions
* Permission settings for pre-approving certain safe operations
* Activity logs that show all tool executions with their results

### Resources

Resources provide structured access to information that the AI application can retrieve and provide to models as context.

#### How Resources Work

Resources expose data from files, APIs, databases, or any other source that an AI needs to understand context. Applications can access this information directly and decide how to use it - whether that's selecting relevant portions, searching with embeddings, or passing it all to the model.

Each resource has a unique URI (e.g., `file:///path/to/document.md`) and can declare its MIME type for appropriate content handling.

Resources support two discovery patterns:

* **Direct Resources** - fixed URIs that point to specific data. Example: `calendar://events/2027-06` - returns calendar availability for June 2027
* **Resource Templates** - parameterized URIs for flexible queries. Example: `travel://activities/{city}/{category}` - returns activities by city and category. For example, `travel://activities/Barcelona/museums` returns all museums in Barcelona

Resource Templates can include metadata such as title, description, and expected MIME type, making them discoverable and self-documenting.

**Protocol operations:**

| Method | Purpose | Returns |
| - | - | - |
| `resources/list` | List available direct resources | Array of resource descriptors |
| `resources/templates/list` | Discover resource templates | Array of resource template definitions |
| `resources/read` | Retrieve resource contents | Resource data with metadata |
| `completion/complete` | Suggest parameter values | Array of suggested values |
| `subscriptions/listen` | Monitor resource changes | Stream of update notifications |

To watch specific resources for changes, a client sends a [`subscriptions/listen`](/specification/2026-07-28/basic/patterns/subscriptions) request with the resource URIs listed in the `resourceSubscriptions` filter. Servers that support update notifications for individual resources declare `"subscribe": true` in their `resources` capability. The server delivers `notifications/resources/updated` on the resulting stream whenever a watched resource changes.

#### Example: Getting Travel Planning Context

Continuing with the travel planning example, resources provide the AI application with access to relevant information:

* **Calendar data** (`calendar://events/2027-06`) - Checks user availability
* **Travel documents** (`file:///Documents/Travel/passport.pdf`) - Accesses important documents
* **Travel preferences** (`travel://preferences/europe`) - Looks up preferred airlines and hotel types
* **Previous itineraries** (`travel://past-trips/spain-2023`) - References past trips
* **Weather forecast** (`weather://forecast/Barcelona/2027-06-15`) - Looks up the weather for a travel date

The AI application retrieves these resources and decides how to process them, whether selecting a subset of data using embeddings or keyword search, or passing raw data directly to the model.

In this case, it provides calendar data, weather information, travel preferences, and past trips to the model, enabling it to check availability, look up weather patterns, and follow the user's preferences.

The AI application reads each resource with a `resources/read` request:

```json theme={null}
{
  "jsonrpc": "2.0",
  "id": 2,
  "method": "resources/read",
  "params": {
    "uri": "calendar://events/2027-06",
    "_meta": {
      "io.modelcontextprotocol/protocolVersion": "2026-07-28",
      "io.modelcontextprotocol/clientInfo": {
        "name": "example-client",
        "version": "1.0.0"
      },
      "io.modelcontextprotocol/clientCapabilities": {
        "elicitation": {}
      }
    }
  }
}
```

The result contains the resource contents and two [caching hints](/specification/2026-07-28/server/utilities/caching). `ttlMs` is how long the client may consider the result fresh, in milliseconds, and a `cacheScope` of `"private"` means that caches must not share it across authorization contexts:

```json theme={null}
{
  "jsonrpc": "2.0",
  "id": 2,
  "result": {
    "resultType": "complete",
    "contents": [
      {
        "uri": "calendar://events/2027-06",
        "mimeType": "application/json",
        "text": "{\"busy\":[{\"startDate\":\"2027-06-03\",\"endDate\":\"2027-06-04\"}]}"
      }
    ],
    "ttlMs": 60000,
    "cacheScope": "private",
    "_meta": {
      "io.modelcontextprotocol/serverInfo": {
        "name": "calendar-email-server",
        "version": "1.0.0"
      }
    }
  }
}
```

**Resource template examples:**

From a weather server:

```json theme={null}
{
  "uriTemplate": "weather://forecast/{city}/{date}",
  "name": "weather-forecast",
  "title": "Weather Forecast",
  "description": "Get weather forecast for any city and date",
  "mimeType": "application/json"
}
```

From a travel server:

```json theme={null}
{
  "uriTemplate": "travel://flights/{origin}/{destination}",
  "name": "flight-search",
  "title": "Flight Search",
  "description": "Search available flights between two airports",
  "mimeType": "application/json"
}
```

These templates enable flexible queries. For weather data, users can access forecasts for any city/date combination. For flights, they can search routes between any two airports.

#### Parameter Completion

Servers that declare the `completions` capability can suggest values for template parameters. For example:

* Typing "Par" for `city` in `weather://forecast/{city}/{date}` might suggest "Paris" or "Park City"
* Typing "JF" for `origin` in `travel://flights/{origin}/{destination}` might suggest "JFK"

When a template has multiple parameters, clients should include the values that are already resolved in `context.arguments`, so the server can narrow its suggestions. Here, the user has chosen `JFK` as the `origin` and typed "Bar" for the `destination`:

```json theme={null}
{
  "jsonrpc": "2.0",
  "id": 3,
  "method": "completion/complete",
  "params": {
    "ref": {
      "type": "ref/resource",
      "uri": "travel://flights/{origin}/{destination}"
    },
    "argument": {
      "name": "destination",
      "value": "Bar"
    },
    "context": {
      "arguments": {
        "origin": "JFK"
      }
    },
    "_meta": {
      "io.modelcontextprotocol/protocolVersion": "2026-07-28",
      "io.modelcontextprotocol/clientInfo": {
        "name": "example-client",
        "version": "1.0.0"
      },
      "io.modelcontextprotocol/clientCapabilities": { "elicitation": {} }
    }
  }
}
```

The server suggests the airport codes for Barcelona and Barbados, which both have flights from JFK:

```json theme={null}
{
  "jsonrpc": "2.0",
  "id": 3,
  "result": {
    "resultType": "complete",
    "completion": {
      "values": ["BCN", "BGI"],
      "total": 2,
      "hasMore": false
    },
    "_meta": {
      "io.modelcontextprotocol/serverInfo": {
        "name": "travel-server",
        "version": "1.0.0"
      }
    }
  }
}
```

The system helps discover valid values without requiring exact format knowledge.

#### User Interaction Model

Resources are application-driven, giving them flexibility in how they retrieve, process, and present available context. Common interaction patterns include:

* Tree or list views for browsing resources in familiar folder-like structures
* Search and filter interfaces for finding specific resources
* Automatic context inclusion or smart suggestions based on heuristics or AI selection
* Manual or bulk selection interfaces for including single or multiple resources

Applications are free to implement resource discovery through any interface pattern that suits their needs. The protocol doesn't mandate specific UI patterns, allowing for resource pickers with preview capabilities, smart suggestions based on current conversation context, bulk selection for including multiple resources, or integration with existing file browsers and data explorers.

### Prompts

Prompts provide reusable templates. They allow MCP server authors to provide parameterized prompts for a domain, or showcase how to best use the MCP server.

#### How Prompts Work

Prompts are structured templates that define expected inputs and interaction patterns. They are user-controlled, requiring explicit invocation rather than automatic triggering. Prompts can be context-aware, referencing available resources and tools to create comprehensive workflows. Similar to resources, prompts support parameter completion to help users discover valid argument values.

**Protocol operations:**

| Method | Purpose | Returns |
| - | - | - |
| `prompts/list` | Discover available prompts | Array of prompt definitions, including the arguments each one accepts |
| `prompts/get` | Retrieve a prompt | Array of prompt messages |
| `completion/complete` | Suggest argument values | Array of suggested values |

#### Example: Streamlined Workflows

Prompts provide structured templates for common tasks. In the travel planning context:

**"Plan a vacation" prompt, as returned by `prompts/list`:**

```json theme={null}
{
  "name": "plan-vacation",
  "title": "Plan a vacation",
  "description": "Guide through vacation planning process",
  "arguments": [
    {
      "name": "origin",
      "description": "City to depart from",
      "required": true
    },
    {
      "name": "destination",
      "description": "City to visit",
      "required": true
    },
    {
      "name": "departureDate",
      "description": "First day of the trip, as YYYY-MM-DD",
      "required": true
    },
    {
      "name": "returnDate",
      "description": "Last day of the trip, as YYYY-MM-DD",
      "required": true
    },
    {
      "name": "budget",
      "description": "Total budget in USD",
      "required": false
    },
    {
      "name": "travelers",
      "description": "Number of travelers",
      "required": false
    },
    {
      "name": "interests",
      "description": "Comma-separated list of interests"
    }
  ]
}
```

Prompt arguments don't have types. Every value is sent as a string, so use `description` to specify the expected format. Arguments are optional unless `required` is `true`.

Rather than unstructured natural language input, the prompt system enables:

1. Selection of the "Plan a vacation" template
2. Structured input: New York to Barcelona, June 15-22, \$3000, 2 travelers, interested in beaches, architecture, and food
3. Consistent workflow execution based on the template

#### User Interaction Model

Prompts are user-controlled, requiring explicit invocation. The protocol gives implementers freedom to design interfaces that feel natural within their application. Key principles include:

* Easy discovery of available prompts
* Clear descriptions of what each prompt does
* Natural argument input with validation
* Transparent display of the prompt's underlying template

Applications typically expose prompts through various UI patterns such as:

* Slash commands (typing "/" to see available prompts like /plan-vacation)
* Command palettes for searchable access
* Dedicated UI buttons for frequently used prompts
* Context menus that suggest relevant prompts

## Server Instructions

A server can return `instructions` in its [`server/discover`](/specification/2026-07-28/server/discover) result to tell the model how to use the server as a whole, such as the order in which to call its tools. The AI application can add them to the model's context.

```json theme={null}
{
  "instructions": "Call searchFlights and searchHotels before bookVacation. Search results expire after 10 minutes."
}
```

The model might not see or follow the instructions, so enforce permissions and limits in the server's code. The `description` in `serverInfo` is for display and logging, not for the model.

## Bringing Servers Together

The real power of MCP emerges when multiple servers work together, combining their specialized capabilities through a unified interface.

### Example: Multi-Server Travel Planning

Consider a personalized AI travel planner application, with three connected servers:

* **Travel Server** - Handles flights, hotels, and itineraries
* **Weather Server** - Provides climate data and forecasts
* **Calendar/Email Server** - Manages schedules and communications

#### The Complete Flow

1. **User invokes a prompt with parameters:**

   The user picks "Plan a vacation" and fills in its arguments. The client sends a `prompts/get` request to the Travel Server:

   ```json theme={null}
   {
     "jsonrpc": "2.0",
     "id": 4,
     "method": "prompts/get",
     "params": {
       "name": "plan-vacation",
       "arguments": {
         "origin": "New York",
         "destination": "Barcelona",
         "departureDate": "2027-06-15",
         "returnDate": "2027-06-22",
         "budget": "3000",
         "travelers": "2",
         "interests": "beaches, architecture, food"
       },
       "_meta": {
         "io.modelcontextprotocol/protocolVersion": "2026-07-28",
         "io.modelcontextprotocol/clientInfo": {
           "name": "example-client",
           "version": "1.0.0"
         },
         "io.modelcontextprotocol/clientCapabilities": { "elicitation": {} }
       }
     }
   }
   ```

   The server returns messages that the AI application adds to the conversation:

   ```json theme={null}
   {
     "jsonrpc": "2.0",
     "id": 4,
     "result": {
       "resultType": "complete",
       "description": "Guide through vacation planning process",
       "messages": [
         {
           "role": "user",
           "content": {
             "type": "text",
             "text": "Plan a vacation from New York to Barcelona for 2 travelers, from 2027-06-15 to 2027-06-22, with a total budget of $3000. Interests: beaches, architecture, food.\n\nUse the calendar, travel preferences, and past trips provided as context. Search for flights and hotels within the budget, and check the weather for the travel dates. Propose one package. After the user agrees, book it, add the trip to the calendar, and email a confirmation."
           }
         }
       ],
       "_meta": {
         "io.modelcontextprotocol/serverInfo": {
           "name": "travel-server",
           "version": "1.0.0"
         }
       }
     }
   }
   ```

2. **User selects resources to include:**
   * `calendar://events/2027-06` (from Calendar/Email Server)
   * `travel://preferences/europe` (from Travel Server)
   * `travel://past-trips/spain-2023` (from Travel Server)

3. **AI processes the request using tools:**

   The AI application first reads all selected resources to gather context for the model - identifying available dates from the calendar, learning preferred airlines and hotel types from travel preferences, and discovering previously enjoyed locations from past trips.

   Using this context, the model then follows the prompt provided by the Travel Server. The AI application exposes the tools from all three servers to the model, so a prompt from the Travel Server can lead the model to call `checkWeather` on the Weather Server.

   As a result, the model calls a series of tools:

   * `searchFlights` (from Travel Server) - Queries airlines for New York to Barcelona flights
   * `searchHotels` (from Travel Server) - Finds hotels within the specified budget
   * `checkWeather` (from Weather Server) - Retrieves climate forecasts for travel dates

   The model then uses this information to create the booking and following steps, with the AI application requesting approval from the user where necessary:

   * `bookVacation` (from Travel Server) - Books the flights and hotel. The server asks the user to confirm the booking through [elicitation](/docs/2026-07-28/learn/client-concepts#elicitation)
   * `createCalendarEvent` (from Calendar/Email Server) - Adds the trip to the user's calendar
   * `sendEmail` (from Calendar/Email Server) - Sends confirmation with trip details

**The result:** Through multiple MCP servers, the user researched and booked a Barcelona trip tailored to their schedule. The "Plan a vacation" prompt guided the AI to combine Resources (calendar availability and travel history) with Tools (searching flights and hotels, booking them, updating the calendar) across different servers—gathering context and executing the booking. A task that could have taken hours was completed in minutes using MCP.