# Versioning
Source: https://modelcontextprotocol.io/docs/2026-07-28/learn/versioning

The Model Context Protocol uses string-based version identifiers following the format
`YYYY-MM-DD`, to indicate the last date backwards incompatible changes were made.

> [!NOTE]
>
> The protocol version will *not* be incremented when the
> protocol is updated, as long as the changes maintain backwards compatibility. This allows
> for incremental improvements while preserving interoperability.

## Revisions

Revisions may be marked as:

* **Draft**: in-progress specifications, not yet ready for consumption.
* **Current**: the current protocol version, which is ready for use and may continue to
  receive backwards compatible changes.
* **Final**: past, complete specifications that will not be changed.

The **current** protocol version is [**2026-07-28**](/specification/2026-07-28/).

## Feature States

Individual features of the specification may additionally be marked as
**Deprecated** under the
[feature lifecycle and deprecation policy](/community/feature-lifecycle):
the feature remains part of the specification, but is scheduled for removal.
Deprecated features document a migration path (or state that none is required)
and remain in the specification for at least twelve months, or at least
ninety days under the policy's
[expedited-removal exception](/community/feature-lifecycle#expedited-removal),
before they become eligible for removal, after which they may be **Removed**
in a future revision.

Features that are currently Deprecated are listed in the
[deprecated features registry](/specification/2026-07-28/deprecated).

## Negotiation

Every request declares the protocol version it is using via the
`io.modelcontextprotocol/protocolVersion` key in its
[`_meta`](/specification/2026-07-28/basic/index#_meta) field, and the server accepts or
rejects each request independently. On Streamable HTTP, the same value is also carried
in the
[`MCP-Protocol-Version` header](/specification/2026-07-28/basic/transports/streamable-http#protocol-version-header).
Clients and servers **MAY** support multiple protocol versions simultaneously.

If the server does not support the requested version, it responds with an
[`UnsupportedProtocolVersionError`](/specification/2026-07-28/basic/versioning#protocol-version-negotiation)
listing the versions it does support. The client can then retry the request with a
mutually supported version, or surface an error to the user if none exists.

Clients that want to select a version up front can call
[`server/discover`](/specification/2026-07-28/server/discover), a mandatory RPC that
returns the server's supported protocol versions, capabilities, and identity in a
single request. Calling it is optional: a client is free to send any request directly
and handle a version error if one comes back.

For interoperability with servers and clients that implement the
handshake-based protocol revisions (`2025-11-25` and earlier), see
[Backward Compatibility](/specification/2026-07-28/basic/versioning#backward-compatibility-with-initialization-based-versions).